Agents

Designing, building, and running AI agents with Claude.

Showing 12 of 140 resources

Article
Oct 8, 2026

Building effective agent automations

A reference implementation walkthrough for a scheduled Claude Managed Agents automation, with the config files and six rules for avoiding common failure modes.

Claude Platform
(opens in new tab)
Article
Oct 7, 2026

Automating eval design and hillclimbing with Claude

Principles for designing evals and hillclimbing against them without fooling yourself, and how the claude-api skill's build-eval and hillclimb commands put them to work.

Claude Platform
(opens in new tab)
Article
Oct 5, 2026

How Cresta turned CX expertise into an agent builder on the Claude Agent SDK

See how Cresta built Conductor, an agent that builds other agents, on the Claude Agent SDK, and how the team evaluates it with every new Claude model.

Claude Platform
Webinar
On demand

Building with the Claude 5.5 Family: Choosing the Right Model and Getting More from Every Token

Claude Sonnet 5.5 joins Opus 5.5 on the Claude Platform as a faster, lower-cost complement. In this session, Anthropic’s…

(opens in new tab)
Webinar
On demand

Claude in Microsoft Foundry: Tool Integrations in Practice

A single well-crafted prompt only gets an agent so far. This session shows how to take agents further with tool integrations…

Claude Platform
(opens in new tab)
Article
Sep 30, 2026

How Anthropic's sales team rebuilt inbound with Claude Managed Agents

Carl Johnson, a sales development leader at Anthropic, shares how a Claude-powered buying agent now answers most inbound customers, and how that changed the way our sales team works.

Claude Platform
Webinar
On demand

Claude in Microsoft Foundry: Tool Integrations in Practice

A single well-crafted prompt only gets an agent so far. This session shows how to take agents further with tool integrations…

Claude Platform
(opens in new tab)
Article
Sep 29, 2026

Agents you can coach: how Asana builds human-agent teams with Claude

Arnab Bose, Chief Product Officer at Asana, on how Asana runs AI agents as teammates with scoped roles, shared memory, and work that everyone can see. ‍

Claude Platform
Article
Sep 28, 2026

Automating eval design and hillclimbing with Claude

Principles for designing evals and hillclimbing against them without fooling yourself, and how the claude-api skill's build-eval and hillclimb commands put them to work.

Claude Platform
(opens in new tab)
Article
Sep 28, 2026

Building with Claude Sonnet 5.5

When to choose Sonnet over Opus, what it costs, and how to tune it.

Claude Platform
(opens in new tab)
Article
Sep 28, 2026

A new approach to agent security with Claude Managed Agents and NVIDIA

Note: This blog has been updated from its original version to include additional technical details on Claude Managed Agents.

Claude Platform
Article
Sep 25, 2026

Build plugins for Claude

You can now submit plugins to the Claude directory through a new developer portal, track them through review, and see usage analytics once they’re live.

Claude apps