Articles
News, announcements, and stories from Anthropic about Claude and the people building with it.
Featured resource 1 of 5: Turn ideas into physical objects with Claude 3D Builds
Showing 12 of 55 resources
Seven security projects for defenders to start now
Anthropic Cybersecurity Lead Michael Moore shares seven longer-term projects that security teams should start now to keep hardening against AI-enabled attacks.
Advancing Claude for Microsoft 365
Bringing Salesforce into Claude
Sellers can now research companies, prep for calls, review pipeline, and draft CRM updates with our new Salesforce in Claude plugin.
Introducing a model router for Claude Enterprise
Giving defenders the advantage in the AI transition
Anthropic Cybersecurity Lead Michael Moore shares steps security teams can take now to defend against AI-enabled attacks, and why he thinks AI will favor defenders in the long run.
Claude Enterprise supports Microsoft Purview sensitivity labels (MIP)
Containing AI agents with honeytokens
We show how honeytokens, combined with inference hooks, can detect and stop agents that exceed their scope or escape their sandboxes.
KPMG's Todd Lohr on AI when your data is also your clients' data
Todd Lohr, KPMG US Vice Chair and Head of Client Technology & Innovation, on adopting frontier AI and building safeguards at the same time, and what that means for a firm that holds its clients' most sensitive data.
More visibility and control over Claude Enterprise for security teams
Smart reports, surveys, and pooled group budgets for Claude Enterprise
In many organizations, members have identified the unique work that Claude can unlock. The next step is expanding that work to every team.
IDC brings Quanta into Claude and adopts Claude across the company
IDC integrated Claude as part of its Quanta platform, and it has rolled Claude out across its own business
Introducing artifacts for legal work
Claude for Legal now includes ready-to-use artifacts for legal work that teams can adapt with their own data and connectors, and share across the business.