Coding

Writing, reviewing, and shipping software with Claude.

Showing 12 of 146 resources

Webinar
On demand

Building with MCP and Claude Code: Sentry's 0 to 1 Story

Discover how leading organizations are transforming their workflows with Model Context Protocol (MCP) and Claude Code. Join…

MCP 1 more: Claude Code
Article
Dec 1, 2025

What are the key benefits of transitioning to agentic coding for software development?

Agentic coding transforms how developers work—instead of suggesting code snippets, AI agents like Claude Code execute entire tasks autonomously. Discover the key benefits driving this shift and how to get started using Claude Code.

Claude Code
Article
Nov 25, 2025

Using CLAUDE.md files: Customizing Claude Code for your codebase

A practical guide for using CLAUDE.md files to optimize your use of Claude Code.

Claude Code
Article
Nov 17, 2025

How three YC startups built their companies with Claude Code

From non-technical founders winning government contracts to solo devs building at scale, here’s how agentic coding is re-writing the startup playbook.

Claude Code
Article
Nov 12, 2025

Improving frontend design through Skills

Best practices for building richer, more customized frontend design with Claude and Skills.

Claude apps
Webinar
On demand

Transform Legacy Systems into Strategic Assets: Code Modernization with AI

Join Anthropic and Deloitte for a webinar on how leading enterprises are using agentic AI to accelerate modernization…

Claude Code
Article
Oct 30, 2025

How Brex improves code quality and productivity with Claude Code

Learn how Claude Code breaks down barriers between technical and non-technical teams by making programming easier and more accessible.

Claude Code
Article
Oct 30, 2025

Introduction to agentic coding

Move from fragmented AI code snippets to deploying integrated features with agentic coding that understands your entire codebase.

Claude Code
Article
Oct 28, 2025

Fix software bugs faster with Claude

Turn debugging from detective work into systematic problem-solving. Analyze errors, trace root causes, and implement fixes faster.

Claude Code
Article
Oct 27, 2025

How to integrate APIs seamlessly

Build resilient API integrations from the start. Handle authentication, rate limits, and edge cases before they break production.

Claude Code
Article
Oct 20, 2025

Claude Code on the web

Claude Code
Webinar
On demand

Claude Code Best Practices: Power User Insights from Lightspeed Portfolio Companies

Join Anthropic for an intimate technical session showing Anthropic’s best practices for getting the most from Claude Code. This…

Claude Code