Cybersecurity

Finding vulnerabilities and defending systems with Claude.

Showing 10 of 21 resources

Article
Jul 22, 2026

How Outtake built a cyber investigator on Claude

How Outtake ensures multi-hour agent sessions stay on track to uncover attack network operations

Claude Code 1 more: Claude Platform
Article
Jul 21, 2026

How Anthropic secures its AI-native software development lifecycle

Anthropic Deputy CISO, Jason Clinton, details how the Security Engineering team secures a SDLC that has AI authoring 80% of merged code.

Claude Code 2 more: Claude Tag and Claude Enterprise
Webinar
On demand

Claude Security: Putting Claude to Work for Defenders

The metric that matters for security teams today is time from scan to shipped fix. Claude Security is built around closing that…

Claude Security 1 more: Claude Code
(opens in new tab)
Article
May 27, 2026

Using LLMs to secure source code

We share best practices for how you can work with Claude Opus to build a threat model, discover vulnerabilities in your codebase, then verify, triage, and patch them.

Article
May 21, 2026

How our partners are putting Opus to work for cybersecurity

Learn how companies like Wiz, Palo Alto Networks, and Accenture are using Claude Opus to find and fix vulnerabilities faster and deploy AI defense at scale.

Claude Security 1 more: Claude Platform
Article
May 12, 2026

How Anthropic's cybersecurity team built a threat detection platform with Claude Code

Jackie Bow, technical lead for Anthropic's Detection Platform Engineering team, shares how her team uses Claude Code to build tools that automate alert triage, accelerate investigations, and transform how security analysts work.

Claude Code
Article
Apr 30, 2026

Claude Security is now in public beta

Claude Security is now in public beta for Claude Enterprise customers. Scan code for vulnerabilities and generate proposed fixes with Opus 4.7, on the Claude Platform, or through technology and services partners building with Claude. ‍

Claude Security
Webinar
On demand

Long Running Agents: How Outtake built a cyber investigator on Claude

AI is making it cheaper and faster for bad actors to operate online. In response, Outtake built a fleet of cyber agents to fight…

Claude Platform
(opens in new tab)
Article
Apr 10, 2026

Preparing your security program for AI-accelerated offense

AI is changing the speed at which vulnerabilities are found and exploited. We're publishing an initial set of recommendations to shore up your defenses based on our own findings and security practices.

Claude Enterprise
Article
Aug 6, 2025

Automate security reviews with Claude Code

Claude Code

Showing 10 of 21 resources

View previous