Data and analytics
Exploring, analyzing, and visualizing data with Claude.
Featured resource 1 of 5: Build live dashboards and animate explainers with Claude
Showing 8 of 8 resources
Introducing Claude Whiteboards, Claude Sheets, and Claude Data
Now you can brainstorm on whiteboards, build sheets, and share data directly in Claude.
Build live dashboards and animate explainers with Claude
Claude Dashboards and Claude Motion are now in beta. Docs, Slides, and Design are out of beta and on every Claude plan, including Free.
Self-service data analytics in Slack: how Anthropic deploys Claude Tag for ad-hoc questions
Claude Code for Data Engineering
Data engineers are well acquainted with fire drills. A pipeline breaks, but no one knows why or what's impacted downstream. A…
Claude for Marketing Ops and Analytics
Two members of Anthropic's marketing team, Ian Chan and Annabel Custer, will show the Claude Cowork workflows they run every…
How Anthropic enables self-service data analytics with Claude
Claude now creates interactive charts, diagrams and visualizations
Introducing the analysis tool in Claude.ai
Claude can now write and run JavaScript code directly in Claude.ai through the analysis tool, enabling precise data analysis and real-time insights with mathematically accurate results.