Education
How schools, teachers, and students work with Claude.
Featured resource 1 of 3: Anthropic’s approach to teaching and learning AI
Showing 3 of 3 resources
Claude for Teachers, now available for U.S. K-12 schools and districts
Starting today, Claude for Teachers is available for U.S. K-12 schools and districts as a free Enterprise offering. This includes premium Claude capabilities like teaching skills grounded in learning science and a direct connection to academic standards in all 50 states. Claude for Teachers is free for qualifying organizations through July 30, 2028.
Anthropic’s approach to teaching and learning AI
Claude Academy gives users the educational tools they need to learn how to use AI effectively. In this post, we highlight why we’re launching it and how our own approach to teaching and learning influenced its development.
Introducing Claude for Education
Claude for Education is a version of Claude tailored for higher education institutions. It launches with Learning mode, campus-wide access at Northeastern University, the London School of Economics and Political Science, and Champlain College, and new programs for students.