Enterprise announcements

The latest on how enterprises and partners are adopting and building with Claude and other enterprise announcements.

Showing 12 of 17 resources

Article
Dec 18, 2026

Morgan Stanley works with Claude to investigate financial differences and help fund administration

Morgan Stanley worked with Anthropic to create agents that trace information and investigate exceptions, giving finance and fund specialists more time for work that requires their judgment.

Article
Dec 17, 2026

How T-Mobile uses Claude to reimagine the customer experience

From launching new wireless experiences to tackling complex engineering challenges in minutes, T-Mobile is using Claude to improve how it builds technology and delivers better customer experiences.

Claude Code
Article
Dec 15, 2026

Bringing Salesforce into Claude

Sellers can now research companies, prep for calls, review pipeline, and draft CRM updates with our new Salesforce in Claude plugin.

Claude Enterprise
Article
Dec 14, 2026

Introducing the reseller program for the Claude Partner Network

Article
Dec 2, 2026

New ways to build with Claude on AWS

Claude Managed Agents for Amazon Bedrock and Claude via AWS AI Factories give customers more choice in how they build agents and where they deploy Claude.

Claude Managed Agents
Article
Nov 12, 2026

J.Crew brings its signature approach to styling to life with Claude

J.Crew's new Style Advisor uses Claude to offer a more personalized way to shop online, with complete looks instead of individual products.

Claude Code
Article
Nov 9, 2026

JPMorganChase expands Claude Code to more employees across the firm

Claude Code
Article
Oct 28, 2026

IDC brings Quanta into Claude and adopts Claude across the company

IDC integrated Claude as part of its Quanta platform, and it has rolled Claude out across its own business

Claude Cowork 2 more: Claude Code and Claude Enterprise
Article
Oct 21, 2026

HCLTech joins the Claude Partner Network as a Global Premier partner

HCLTech will bring Claude into the solutions it provides for banks, hospitals, telecom companies, and manufacturers.

Article
Sep 28, 2026

A new approach to agent security with Claude Managed Agents and NVIDIA

Note: This blog has been updated from its original version to include additional technical details on Claude Managed Agents.

Claude Platform
Article
Sep 23, 2026

How CodeRabbit, Power Digital, and ThoughtSpot scale with Snowflake and Vercel on Claude Marketplace

CodeRabbit expanded its Vercel plan through Claude Marketplace, and Power Digital and ThoughtSpot expanded their Snowflake capacity using their existing Anthropic commitment.

Claude Platform
Article
Sep 10, 2026

T. Rowe Price brings more of Claude to its investment process

T. Rowe Price's portfolio managers and analysts are working with Claude and Claude Cowork on fundamental research, and its developers are building investment tools with Claude Code.

Claude apps 2 more: Claude Code and Claude Cowork