Financial services

How banks, investors, and advisors work with Claude.

Showing 11 of 22 resources

Article
May 5, 2026

Deploying Claude across financial services

In this guide, we share how financial services firms are using Claude to compress their most time-consuming work, including customer examples and a practical adoption roadmap.

Claude Cowork 1 more: Claude Enterprise
Article
Apr 30, 2026

How Kepler built verifiable AI for financial services with Claude

Inside a platform that indexes 26M+ SEC filings, earnings call transcripts, IR presentations, consensus estimates, and private data across 14,000+ companies and 27 global markets, and how the team behind it built AI that validates every number to the exact filing, page, and line item.

Claude Platform
Article
Feb 24, 2026

Cowork and plugins for finance

New plugins built for how finance actually works, plus cross-app workflows that move with you from Excel to PowerPoint to final deliverable.

Claude Enterprise
Article
Feb 5, 2026

Advancing finance with Claude Opus 4.6

With Claude Opus 4.6, finance teams get better reasoning on complex analyses, cleaner first-pass deliverables, and new tools built for where analysts actually spend their time.

Claude apps
Webinar
On demand

Claude Code for Financial Services: Learn from Boris Cherny, Head of Claude Code

Join Boris Cherny, the inventor of Claude Code, for a hands-on session built for FSI engineering teams. See live demonstrations…

Claude Code
Article
Oct 30, 2025

How Brex improves code quality and productivity with Claude Code

Learn how Claude Code breaks down barriers between technical and non-technical teams by making programming easier and more accessible.

Claude Code
Article
Oct 30, 2025

Building AI agents for financial services

Financial institutions are deploying autonomous AI systems to improve operations while navigating regulatory complexity and risk. Here's how. ‍

Claude Platform
Webinar
On demand

Advancing Claude for Financial Services

Join us for an exclusive look at how leading financial services institutions are transforming their operations with Claude. See…

Claude apps
Webinar
On demand

Transforming Financial Analysis at scale: How BCI leverages Claude's Financial Analysis solution

Join Anthropic and British Columbia Investment Management Corporation (BCI) for a deep dive into how AI tools like Claude’s…

Claude apps 1 more: MCP
Webinar
On demand

Claude Code in Financial Services: From Analyzing Data to Modernizing Legacy Systems

Join Anthropic's technical leaders and our internal finance team for an exclusive deep dive into how Claude Code transforms…

Claude Code
Webinar
On demand

Transforming the world's largest sovereign wealth fund with Agentic AI: NBIM’s journey with Anthropic and AWS

Discover how Norges Bank Investment Management (NBIM), manager of the world's largest sovereign wealth fund valued at ~$1.8…

Claude Platform

Showing 11 of 22 resources

View previous