Government

How public sector teams work with Claude.

Showing 8 of 8 resources

Webinar
Upcoming | Jan 27, 2027

Best Practices for Government: Cyber Defense and Incident Response with Claude

Cyber incidents are on the rise, and defenders need to move faster than ever.

Webinar
Upcoming | Jan 20, 2027

Best Practices for Government: Expanding Claude Across Your Department

You can access Claude through your cloud provider, and now you want to bring it to your teams. Where do you start?

Claude Code
Webinar
On demand

Best Practices for Government: IT Modernization with Claude

Hear directly from a government technology leader on modernizing a legacy system with Claude, what they learned, and how peers can do it securely.

Article
Nov 30, 2026

Verified U.S. public sector cyber defenders can now find and fix hidden vulnerabilities with Claude Mythos in AWS GovCloud

Verified U.S. public sector security teams can now use Claude Mythos 5.2, Opus 5.5, and Sonnet 5.5 for cyber defense, available in AWS GovCloud (US).

Claude Platform
Article
Sep 30, 2026

Claude for Government is now generally available

Claude Code CLI and Claude for Microsoft 365 also now available in early access.

Claude Code
Article
Jul 7, 2026

Bringing Claude Code and Claude Cowork to government

Claude Code 1 more: Claude Cowork
Webinar
On demand

Claude Code for State and Local Governments

A live, demo-first session on how SLED IT and digital services teams are using Claude Code to understand and safely change…

Claude Code
(opens in new tab)
Article
Apr 2, 2025

Claude on Google Cloud’s Vertex AI: FedRAMP High and IL2 Authorized

Claude is now authorized for FedRAMP High and IL2 workloads on Google Cloud's Vertex AI, enabling federal agencies and defense organizations to use our models while meeting strict compliance requirements.

Claude Platform