Guides

Step-by-step walkthroughs and practical playbooks for getting the most out of Claude.

Showing 11 of 18 resources

Guide
49 min read

The AI investment firm

We draw from our work with investment firms to outline best practices for AI adoption, and the work Claude takes on for each team.

Guide
38 min read

Claude Science product guide

A practical deployment guide: which Claude surface to use when, and how to roll out Claude Science in a research org.

Claude Science
Guide
35 min read

The Enterprise AI Transformation Guide for Life Sciences

A step-by-step guide to deploying AI in regulated science — from governance and compliance to pilots that scale.

Claude Enterprise
Guide
28 min read

Claude Cowork product guide

Turn your ideas into decks, docs, and more with Claude — setup, plugins, six workflows, and best practices.

Claude Cowork
Guide
69 min read

Zero Trust for AI Agents

Apply Zero Trust to AI agents: the threat landscape, tiered security controls, and a workflow for deploying agents securely.

Claude Code MCP
Guide
32 min read

Claude for the legal industry

A practical deployment guide: Claude products for legal teams, real workflow examples, and a phased rollout roadmap.

Claude Enterprise
Guide
24 min read

Claude for the financial industry

A practical deployment guide: Claude products, real-world financial services examples, and a phased rollout roadmap.

Claude Enterprise
Guide
85 min read

The Founder's Playbook: Building an AI-Native Startup

Map the shortest path from idea to exit — how founders use AI at every stage to validate, build, launch, and scale.

Claude Platform Claude Code
Guide
35 min read

Deploying Claude across your organization: How Anthropic uses Cowork

A practical guide to deploying Claude Cowork - use cases, pilot structure, and lessons from Anthropic and its customers.

Claude Cowork
Guide
34 min read

The Code Modernization Playbook

Transform legacy systems with agentic coding: use cases, ROI, and a phased plan for modernizing with Claude Code.

Claude Code
Guide
34 min read

The Enterprise AI Transformation Guide for Retail

Accelerate your enterprise AI transformation with lessons from retailers already seeing measurable ROI.

Claude Enterprise