Healthcare & life sciences

How care teams, researchers, and life sciences companies work with Claude.

Showing 10 of 10 resources

Article
Dec 15, 2026

Making Claude Science easier to use and share

Researchers can now use Claude Science alongside their other projects and tools in Claude.

Claude Science
Article
Nov 10, 2026

How Curative is building a national provider network with agents on Claude

Curative’s deal-making agent negotiates 2,000+ provider contracts a week.

Claude Platform 1 more: Claude Code
Article
Sep 14, 2026

How healthcare organizations use Claude Tag

How Insight Health, Tennr, and Medallion are building human-agent teams with Claude Tag.

Claude Tag
Webinar
On demand

Claude Science AMA: How to accelerate scientific discovery

A scientist's work is scattered across dozens of disconnected tools, databases, and compute environments — every transition…

Claude Science
(opens in new tab)
Article
Apr 28, 2026

Onboarding Claude Code like a new developer: Lessons from 17 years of development

The methodology that onboards new developers to MacCoss Lab's 700,000-line codebase works on Claude Code, too. Here's how Brendan MacLean, a Claude Developer Ambassador whose lab is part of our Claude for Open Source program, did it.

Claude Code
Webinar
On demand

Claude Code for Healthcare: How Physicians Build with AI

Healthcare workers are using Claude Code to build tools for patient care. See what they've made, and get your questions answered…

Claude Code
(opens in new tab)
Article
Apr 8, 2026

How Carta Healthcare gets AI to reason like a clinical abstractor

Inside a clinical data abstraction platform processing 22,000 surgical cases a year—and how the team reached 99% accuracy by getting context engineering right. ‍

Claude Platform
Webinar
On demand

From 0 to 1: How Zingage Built AI-Powered Home Care on Claude

Victor Hunt, Co-founder and CEO, built Zingage from a personal mission into an AI-powered platform serving 400+ home care…

Claude Platform
(opens in new tab)
Article
Oct 30, 2025

Building AI agents for healthcare and life sciences

AI agents are delivering measurable results in healthcare and life sciences while navigating the industry's unique regulatory complexity and safety standards. Here's how.

Claude Platform
Webinar
On demand

Claude for Life Sciences: Accelerating Discovery from Hypothesis to Breakthrough

Join us for an exclusive look at how leading pharmaceutical companies and research institutions are transforming their R&D…

Claude Science