Insights

Research, trends, and analysis on how AI is reshaping the way organizations work, plan, and build.

Showing 12 of 18 resources

Article
Dec 9, 2026

The political economy of multi-agent governance

Groups of AI agents can fail together even when each one acts sensibly. We look at five classic failures of collective action, four of them observed in our own systems, and test potential mitigations drawn from the history of “multi-human systems.”

Claude Platform
(opens in new tab)
Article
Dec 3, 2026

Containing AI agents with honeytokens

We show how honeytokens, combined with inference hooks, can detect and stop agents that exceed their scope or escape their sandboxes.

Claude Enterprise
(opens in new tab)
Article
Dec 3, 2026

Understanding the business value of Claude Code

We share findings from the IDC study, sponsored by Anthropic, of how four enterprises use Claude Code across the software development life cycle and the value they have realized.

Claude Code
Article
Nov 25, 2026

Migrating our Messages API to Rust

How we used the existing Messages API to verify the new one, with teams of Claude agents tracking down and fixing differences between the Python and Rust versions.

Claude Platform
(opens in new tab)
Article
Nov 13, 2026

Building strong safety evaluations

Recommendations for designing, running, and reporting safety evaluations, based on our own experiences.

(opens in new tab)
Article
Nov 9, 2026

Claude can design electronic prototypes from start to finish

We asked Claude to design three electronic devices: a speakerphone, a voice-assistant hub, and a handheld virtual pet. The prototypes worked without any fixes to their circuitry.

(opens in new tab)
Article
Nov 6, 2026

The components of agent memory

For Claude to learn from experience, it has to decide what's worth remembering before it knows what's next. Here's how "dreaming" helps it organize memory and correct mistakes.

Claude Platform
(opens in new tab)
Article
Oct 22, 2026

LLMs are making formal software verification feasible at a much larger scale

We need ways to prove that code is free of bugs. Formal software verification could provide this guarantee.

(opens in new tab)
Article
Sep 25, 2026

What a task costs on Opus 5.5

The same token price can cost very different amounts per task. Learn what Claude Code tasks cost on Opus 5.5 and which settings change the bill.

Claude Code
(opens in new tab)
Article
Sep 24, 2026

Coding sessions are longer and use more context. Claude Opus 5.5 is built with that in mind.

Our latest Opus model is priced and trained to optimize costs for how developers code now.

Claude Code 1 more: Claude Enterprise
Article
Sep 2, 2026

Building commerce agents with Claude

Retailers running shopping agents on Claude have seen carts up to 35% larger and shoppers 60% more likely to complete a purchase.

Claude Platform
Article
Jul 7, 2026

How people are using Claude Cowork

In a sample of Claude Cowork sessions, we found that roughly half of all usage comprises “the work around the work”—tasks that are part of a broad swath of jobs, but are rarely a person’s core responsibility.

Claude Cowork