Knowledge work

Research, analysis, documents, and meetings with Claude.

Showing 12 of 83 resources

Article
Oct 6, 2026

Claude now works with Google Docs, Sheets, and Slides

Teams that run on Google Workspace can now bring Claude into their files or work on their files directly from Claude, with our new add-on and Google Docs, Sheets, and Slides connectors (in beta).

Claude Enterprise
Article
Sep 29, 2026

Agents you can coach: how Asana builds human-agent teams with Claude

Arnab Bose, Chief Product Officer at Asana, on how Asana runs AI agents as teammates with scoped roles, shared memory, and work that everyone can see. ‍

Claude Platform
Webinar
On demand

Opus 5.5 for Work

Claude Opus 5.5 is now available, and it’s our most capable Opus model for everyday work. It communicates more naturally and it…

Claude apps
(opens in new tab)
Article
Sep 24, 2026

Claude Tag now supports personal connectors in channels

Claude Tag can now use your connectors for requests you make in a channel. Nobody else can use them, and you're in control of how to present the output.

Claude Tag
Article
Sep 22, 2026

Getting the most out of Opus 5.5 in Claude and Claude Code

How to prompt Opus 5.5, steer a long run, and check your results in Claude apps and Claude Code.

Claude Code 1 more: Claude apps
(opens in new tab)
Article
Sep 17, 2026

Projects redesigned: from folder to conversation

A new experience for Claude projects, now available in beta in Claude Code

Claude Code
Article
Sep 16, 2026

Claude Cowork and chat are now one Claude

You don’t have to choose where a task goes. Claude does more of the work.

Claude apps 1 more: Claude Cowork
Article
Sep 14, 2026

How healthcare organizations use Claude Tag

How Insight Health, Tennr, and Medallion are building human-agent teams with Claude Tag.

Claude Tag
Webinar
On demand

Getting Started with Claude Design

You don't need to be a designer to build a polished, on-brand deck, one-pager or prototype. If you have Claude Enterprise, you…

Claude Design
(opens in new tab)
Article
Aug 28, 2026

How Anthropic employees use Claude Tag

Producing customer-ready collateral, compiling weekly issue reports, and running legal review, all where the work already happens.

Claude Tag
Article
Aug 26, 2026

Claude gets its own browser in Cowork

Claude opens its own browser to navigate sites, read pages, and fill forms, inside the desktop app.

Claude Cowork 1 more: Claude apps
Article
Aug 26, 2026

Claude in Chrome is generally available

Give Claude a task in your browser, work across tabs, and continue the conversation in the desktop, mobile, and web apps.

Claude Cowork 1 more: Claude apps