Law

How law firms and in-house legal teams work with Claude.

Showing 9 of 9 resources

Webinar
Dec 15, 2026

How legal teams can get started with Claude

See how ready-to-use artifacts get your team started quickly, and how Claude works in Word and Outlook.

Article
Oct 28, 2026

Introducing artifacts for legal work

Claude for Legal now includes ready-to-use artifacts for legal work that teams can adapt with their own data and connectors, and share across the business.

Claude Enterprise
Article
Aug 17, 2026

How ABC Legal turned every employee into a builder with Claude Managed Agents

ABC Legal transformed their organization’s AI adoption from scattered experiments to a governed fleet of specialized agents with Claude.

Claude Enterprise
Article
Jul 8, 2026

Working at the frontier: How Thomson Reuters builds AI for high-stakes professional work

Joel Hron, CTO at Thomson Reuters, has spent years putting AI inside products trusted by lawyers and accountants. Here is why he considers Claude Fable 5 a critical evolution in what’s possible with AI for knowledge work. ‍

Claude Platform 2 more: Claude Enterprise and Claude Code
Webinar
On demand

How legal teams put Claude to work

Over the last few months, in-house legal teams and firms have put Claude Cowork to work on the documents that eat the week —…

Claude Cowork
(opens in new tab)
Article
May 15, 2026

Deploying Claude across the legal industry

We share how legal professionals are using Claude to accelerate their most tedious workflows, covering when to use what product, new connectors, practice-area plugins, and a three-phase adoption roadmap.

Claude Cowork
Article
May 12, 2026

Claude for the legal industry

Claude Cowork
Webinar
On demand

Claude for Legal teams

Watch Claude Cowork tackle the legal work that eats up your week. We'll show how in-house teams and firms are using Cowork…

Claude Cowork
(opens in new tab)
Article
Dec 8, 2025

How Anthropic's legal team cut review times from days to hours with Claude

Mark Pike, Associate General Counsel, shares how our legal team uses Claude to build workflows that automate repetitive tasks like reviewing marketing content and redlining contracts—no coding required.

Claude Enterprise