Nonprofit

How nonprofits work with Claude.

Showing 8 of 8 resources

Webinar
On demand

Claude for Nonprofits: A Staff Guide to Making Claude Useful on Day One

Most nonprofit staff on Claude open a chat, get a decent but generic answer, and go back to doing it by hand.

Claude for Nonprofits
(opens in new tab)
Webinar
On demand

Claude for Nonprofits: An Admin’s Guide to Data Handling and AI Policy

For the admin in charge of your nonprofit's Claude settings: the data answers in writing, plus a one-page AI use policy.

Claude for Nonprofits 1 more: Claude Enterprise
(opens in new tab)
Article
Oct 26, 2026

Expanding Claude for Nonprofits

Our new Claude for Nonprofits plugin brings new skills to every verified nonprofit organization, taking on the operational work that stretches small teams across fundraising, marketing, and hiring.

Webinar
On demand

Claude Corps Cohort 2: How to Become a Host Organization

A lot has changed since you applied to host Claude Corps fellows, and we want you to have what you need for what comes next.…

(opens in new tab)
Webinar
On demand

Claude IT Setup for Nonprofits

A working session for the person who administers Claude at your nonprofit, whether that's an IT lead, Security, or the staffer…

Claude for Nonprofits
(opens in new tab)
Webinar
On demand

Cowork for Nonprofits

Cowork is Claude you can hand off work to, not just chat with: you describe what you need, point it at the source material, and…

Claude for Nonprofits 1 more: Claude Cowork
(opens in new tab)
Webinar
On demand

Claude Corps: How to Become a Host Organization

Many nonprofits want to do more with AI, but not all have the resources or support to realize its benefits on their own. Claude…

Claude for Nonprofits
(opens in new tab)
Webinar
On demand

Claude for Nonprofits: Moving Your Workflow Beyond Chat

A live, hands-on session on what comes after chat — Projects, Skills, and Connectors — shown on real nonprofit workflows so you…

Claude for Nonprofits 1 more: Claude apps
(opens in new tab)