Perspectives

Ideas and points of view on where AI is headed, from builders and leaders thinking through what comes next.

Showing 12 of 44 resources

Article
Dec 18, 2026

Salesforce’s Meir Amiel on why safeguards belong in architecture

Salesforce's Chief Trust and Infrastructure Officer on protecting more than two decades of customer trust, and the questions security leaders should ask before running frontier AI.

Article
Nov 23, 2026

KPMG's Todd Lohr on AI when your data is also your clients' data

Todd Lohr, KPMG US Vice Chair and Head of Client Technology & Innovation, on adopting frontier AI and building safeguards at the same time, and what that means for a firm that holds its clients' most sensitive data.

Claude Enterprise
Article
Oct 22, 2026

Building agents: When to fold subagents into your main agent loop

When building agents in Claude Platform, using fewer subagents in favor of progressively disclosed context and tools can improve quality while reducing cost and latency. Here’s when and how to migrate.

Claude Platform
Article
Oct 13, 2026

Uber's CISO on building an insider threat program for AI

Uber's CISO, Philip Martin, on the importance of monitoring and observability for AI agents, and how Uber's open-source tooling works alongside Enterprise Frontier Safeguards.

Article
Oct 8, 2026

How Block orchestrates Claude Fable across thousands of pull requests

Bradley Axen, Head of AI Capabilities at Block, on how his team evaluates new large language models, how Claude Fable 5 orchestrates company-wide code migrations, and why safeguards are a critical part of deploying frontier intelligence responsibly, at scale.

Claude Enterprise
Article
Oct 6, 2026

How Comcast and Booz Allen use Claude Mythos to find exploit chains and secure their codebases

Security teams at Comcast and Booz Allen used Claude Mythos-class models through Project Glasswing to find, validate, and fix vulnerabilities their existing scanners missed.

Article
Sep 29, 2026

Agents you can coach: how Asana builds human-agent teams with Claude

Arnab Bose, Chief Product Officer at Asana, on how Asana runs AI agents as teammates with scoped roles, shared memory, and work that everyone can see. ‍

Claude Platform
Article
Sep 28, 2026

Automating eval design and hillclimbing with Claude

Principles for designing evals and hillclimbing against them without fooling yourself, and how the claude-api skill's build-eval and hillclimb commands put them to work.

Claude Platform
(opens in new tab)
Article
Sep 25, 2026

Using Claude Code: Spending your effort

What effort really is and when to use which level in Claude Code, from my own tests of three builds and a deep dive into Terminal-Bench 3.0 on Opus 5.5 and Fable 5.1.

Claude Code
(opens in new tab)
Article
Sep 24, 2026

Coding sessions are longer and use more context. Claude Opus 5.5 is built with that in mind.

Our latest Opus model is priced and trained to optimize costs for how developers code now.

Claude Code 1 more: Claude Enterprise
Article
Sep 23, 2026

How to prepare for AI-driven code modernization projects

How to organize AI-driven modernization projects for critical systems and regulated enterprises.

Claude Code
Article
Sep 14, 2026

Deploying AI from pilot to production

In this guide, written with Accenture, we share seven considerations for taking enterprise AI from pilot to production, and the decisions leadership needs to make to get there.

Claude Enterprise