Skip to main content
Products
  • Claude
  • Claude Code
  • Claude Cowork
  • Claude Duet
  • Claude Platform
  • Claude Tag
Specialized
  • Claude Security
  • Claude Science
Capabilities
  • Artifacts
  • Plugins
  • Skills
Extensions
  • Claude in Chrome
  • Claude for Google Workspace
  • Claude for Microsoft 365
Models
  • Mythos (including Fable)
  • Opus
  • Sonnet
  • Haiku
Import to Claude
Download apps
Login (opens in new tab)
Build with
  • Claude Code
  • Claude Platform
  • Claude Ship
  • Code Review
  • Managed Agents
For developers
  • Changelog
  • Claude Academy
  • Community
  • Cookbooks
  • Developer blog
  • Platform Docs
Developer docs
Console
Enterprise
  • Overview
  • Claude Code for Enterprise
  • Claude Platform
  • Claude Ship
Use Cases
  • AI Agents
  • Coding
  • Commerce
Departments
  • Customer support
  • Cybersecurity
  • Legal
  • Sales
Industries
  • Financial advisors
  • Financial services
  • Government
  • Healthcare
  • Higher education
  • K-12 teachers
  • Life sciences
  • Manufacturing
  • Nonprofits
More for enterprises
  • Claude Partner Network
  • Startup program
Browse marketplace
Customers
Contact sales
Insights
  • Resources
  • Articles
  • Webinars
  • Changelog
  • Customer stories
  • Marketplace
  • Anthropic news
Learn
  • Claude Academy
  • Courses
  • Tutorials
  • Use cases
Connect
  • Events
  • Community
  • Overview
  • API
Login
Contact salesTry Claude

Claude Resources

HomeArticlesGuidesWebinarsVideos
HomeArticlesGuidesWebinarsVideos
  • All resources
  • Best practices
  • Perspectives
  • Insights
  • Enterprise
  • Articles
  • Guides
  • Webinars
  • Videos

The developer newsletter

Product updates, how-tos, community spotlights, and more. Delivered monthly to your inbox.

By submitting, you acknowledge the Anthropic Privacy Policy(opens in new tab) and can unsubscribe at any time.

Product updates

The latest news about Claude, including new products, features, and updates.

Article
Dec 21, 2026

Turn ideas into physical objects with Claude 3D Builds

Go from idea to 3D model with Claude 3D Builds, now in beta.

Claude apps

Featured resource 1 of 5: Turn ideas into physical objects with Claude 3D Builds

Showing 4 of 195 resources

Article
May 1, 2024

Introducing the Claude Team plan and iOS app

Claude now offers a Team plan with increased usage and a free iOS app.

Claude apps
Article
Dec 6, 2023

Long context prompting for Claude 2.1

Claude 2.1 excels at retrieving information across its 200K context window, with a simple prompt adjustment improving accuracy from 27% to 98%.

Claude apps
Article
Sep 28, 2023

Claude on Amazon Bedrock now available to every AWS customer

Claude is now generally available on Amazon Bedrock.

Claude Platform
Article
Aug 23, 2023

Claude 2 on Amazon Bedrock

Claude 2 is now available on Amazon Bedrock, helping enterprises like LexisNexis, Lonely Planet, and Ricoh USA build secure, scalable AI applications.

Claude Platform

Showing 4 of 195 resources

View previous

© 2026 Anthropic PBC

Products

  • Claude
  • Claude Code
  • Claude Cowork
  • Claude Duet
  • Claude Tag
  • Claude Science
  • Claude Security
  • Claude Ship
  • Code Review
  • Download app
  • Pricing
  • Log in

Capabilities

  • Artifacts
  • Plugins
  • Skills

Extensions

  • Claude in Chrome
  • Claude for Google Workspace
  • Claude for Microsoft 365

Models

  • Mythos (including Fable)
  • Opus
  • Sonnet
  • Haiku

Enterprise

  • Overview
  • Claude Code for Enterprise

Departments

  • Customer support
  • Cybersecurity
  • Legal
  • Sales

Industries

  • Financial advisors
  • Financial services
  • Government
  • Healthcare
  • Higher education
  • K-12 teachers
  • Life sciences
  • Manufacturing
  • Nonprofits
  • Small business

Programs

  • Campus
  • Frontier Academy
  • Scientists
  • Startups

Developers

  • Developer docs
  • Developer blog
  • Community
  • Console
  • Engineering at Anthropic

Platform

  • Overview
  • Marketplace
  • Claude on AWS
  • Google Cloud
  • Microsoft Foundry
  • Managed Agents

Resources

  • Overview
  • Articles
  • Webinars
  • Changelog
  • Claude partner network
  • Claude Academy
  • Customer stories
  • Events
  • Powered by Claude
  • Service partners

Help and security

  • Availability
  • Check files
  • Regional compliance
  • Report abuse
  • Security and compliance
  • Status
  • Support center

Company

  • Anthropic
  • Careers
  • Policy
  • Research
  • Anthropic news
  • Policy on the AI Exponential
  • Responsible Scaling Policy
  • Transparency

Terms and policies

  • Privacy policy
  • Responsible disclosure policy
  • Terms of service: Commercial
  • Terms of service: Consumer
  • Terms of Service: US K-12
  • Data Processing Agreement: US K-12
  • Usage Policy

Products

  • Claude
  • Claude Code
  • Claude Cowork
  • Claude Duet
  • Claude Tag
  • Claude Science
  • Claude Security
  • Claude Ship
  • Code Review
  • Download app
  • Pricing
  • Log in

Capabilities

  • Artifacts
  • Plugins
  • Skills

Extensions

  • Claude in Chrome
  • Claude for Google Workspace
  • Claude for Microsoft 365

Models

  • Mythos (including Fable)
  • Opus
  • Sonnet
  • Haiku

Enterprise

  • Overview
  • Claude Code for Enterprise

Departments

  • Customer support
  • Cybersecurity
  • Legal
  • Sales

Industries

  • Financial advisors
  • Financial services
  • Government
  • Healthcare
  • Higher education
  • K-12 teachers
  • Life sciences
  • Manufacturing
  • Nonprofits
  • Small business

Programs

  • Campus
  • Frontier Academy
  • Scientists
  • Startups

Developers

  • Developer docs
  • Developer blog
  • Community
  • Console
  • Engineering at Anthropic

Platform

  • Overview
  • Marketplace
  • Claude on AWS
  • Google Cloud
  • Microsoft Foundry
  • Managed Agents

Resources

  • Overview
  • Articles
  • Webinars
  • Changelog
  • Claude partner network
  • Claude Academy
  • Customer stories
  • Events
  • Powered by Claude
  • Service partners

Help and security

  • Availability
  • Check files
  • Regional compliance
  • Report abuse
  • Security and compliance
  • Status
  • Support center

Company

  • Anthropic
  • Careers
  • Policy
  • Research
  • Anthropic news
  • Policy on the AI Exponential
  • Responsible Scaling Policy
  • Transparency

Terms and policies

  • Privacy policy
  • Responsible disclosure policy
  • Terms of service: Commercial
  • Terms of service: Consumer
  • Terms of Service: US K-12
  • Data Processing Agreement: US K-12
  • Usage Policy

© 2026 Anthropic PBC


Add to Preferred Sources