Retail & consumer goods
How retailers and consumer brands work with Claude.
Featured resource 1 of 5: J.Crew brings its signature approach to styling to life with Claude
Showing 6 of 6 resources
Engineers, agents, and Black Friday: what Shopify learned at peak
As part of our Guest Lecture Series, Farhan Thawar, VP and Head of Engineering, shares what the weekend showed about Shopify’s systems, people, and agents.
J.Crew brings its signature approach to styling to life with Claude
J.Crew's new Style Advisor uses Claude to offer a more personalized way to shop online, with complete looks instead of individual products.
Building Claude Commerce Agents
AI is rapidly changing commerce, and consumer brands and platforms are on the move to respond. In today's webinar, Ali Shazal…
Building commerce agents with Claude
Retailers running shopping agents on Claude have seen carts up to 35% larger and shoppers 60% more likely to complete a purchase.
A guide to the anatomy of effective commerce agents
The architecture, latency & cost techniques, and eval practices for agents that make it easier to buy and sell online.
How leading retailers are turning AI pilots into enterprise-wide transformation
Most enterprise AI initiatives start strong and stall fast. Our new guide documents what the organizations pulling ahead are doing differently.