Skip to main content
Products
  • Claude
  • Claude Code
  • Claude Cowork
  • Claude Duet
  • Claude Platform
  • Claude Tag
Specialized
  • Claude Security
  • Claude Science
Capabilities
  • Artifacts
  • Connectors
  • Plugins
  • Skills
Extensions
  • Claude in Chrome
  • Claude for Google Workspace
  • Claude for Microsoft 365
Models
  • Mythos (including Fable)
  • Opus
  • Sonnet
  • Haiku
Import to Claude
Download apps
Login (opens in new tab)
Build with
  • Claude Code
  • Claude Platform
  • Claude Ship
  • Code Review
  • Managed Agents
For developers
  • Changelog
  • Claude Academy
  • Community
  • Cookbooks
  • Developer blog
  • Platform Docs
Developer docs
Console
Enterprise
  • Overview
  • Claude Code for Enterprise
  • Claude Platform
  • Claude Ship
Use Cases
  • AI Agents
  • Coding
  • Commerce
Departments
  • Customer support
  • Cybersecurity
  • Legal
  • Sales
Industries
  • Financial advisors
  • Financial services
  • Government
  • Healthcare
  • Higher education
  • K-12 teachers
  • Life sciences
  • Manufacturing
  • Nonprofits
More for enterprises
  • Claude Partner Network
  • Startup program
Browse marketplace
Customers
Contact sales
Insights
  • Resources
  • Articles
  • Webinars
  • Changelog
  • Customer stories
  • Marketplace
  • Anthropic news
Learn
  • Claude Academy
  • Courses
  • Tutorials
  • Use cases
Connect
  • Events
  • Community
  • Overview
  • API
Login
Contact salesTry Claude

Claude Resources

HomeArticlesGuidesWebinarsVideos
HomeArticlesGuidesWebinarsVideos
  • All resources
  • Agents
  • Coding
  • Cost and ROI
  • Cybersecurity
  • Data and analytics
  • Education
  • Financial services
  • Government
  • Healthcare & life sciences
  • Knowledge work
  • Law
  • Nonprofit
  • Retail & consumer goods
  • Security and compliance
  • Small business
  • Startups
  • Articles
  • Guides
  • Webinars
  • Videos

The developer newsletter

Product updates, how-tos, community spotlights, and more. Delivered monthly to your inbox.

By submitting, you acknowledge the Anthropic Privacy Policy(opens in new tab) and can unsubscribe at any time.

Sales and GTM

Selling, marketing, and growing revenue with Claude.

Article
Dec 15, 2026

Bringing Salesforce into Claude

Sellers can now research companies, prep for calls, review pipeline, and draft CRM updates with our new Salesforce in Claude plugin.

Claude Enterprise

Featured resource 1 of 5: Bringing Salesforce into Claude

Showing 3 of 14 resources

Webinar
On demand

How Anthropic’s sales team run their week with Cowork

Two members of Anthropic's sales team, Travis Bryant, Head of US Mid-Market GTM, and Brittney Tong, Growth Account Executive,…

Claude Cowork
(opens in new tab)
Article
May 20, 2026

How an Anthropic sales leader uses Claude Cowork to run a 4,000-account book

Travis Bryant, Head of US Mid-Market GTM at Anthropic, shares how he uses Claude Cowork to prepare customer briefs and weekly forecasts, and to run an overnight territory scoring that used to take cross-functional teams hundreds of hours. Travis walks through how he uses Claude Cowork to prepare customer briefs, pull weekly forecasts, and score 4,000 accounts overnight.

Claude Cowork
Article
Jan 26, 2026

How Anthropic's Growth Marketing team cut ad creation time from 30 minutes to 30 seconds with Claude Code

Austin Lau, growth marketer at Anthropic, shares how he went from never having opened a terminal to building Figma plugins and automated ad generation workflows, without writing a single line of code.

Claude Enterprise

Showing 3 of 14 resources

View previous

© 2026 Anthropic PBC

Products

  • Claude
  • Claude Code
  • Claude Cowork
  • Claude Duet
  • Claude Tag
  • Claude Science
  • Claude Security
  • Claude Ship
  • Code Review
  • Download app
  • Pricing
  • Log in

Capabilities

  • Artifacts
  • Connectors
  • Plugins
  • Skills

Extensions

  • Claude in Chrome
  • Claude for Google Workspace
  • Claude for Microsoft 365

Models

  • Mythos (including Fable)
  • Opus
  • Sonnet
  • Haiku

Enterprise

  • Overview
  • Claude Code for Enterprise

Departments

  • Customer support
  • Cybersecurity
  • Legal
  • Sales

Industries

  • Financial advisors
  • Financial services
  • Government
  • Healthcare
  • Higher education
  • K-12 teachers
  • Life sciences
  • Manufacturing
  • Nonprofits
  • Small business

Programs

  • Campus
  • Frontier Academy
  • Scientists
  • Startups

Developers

  • Developer docs
  • Developer blog
  • Community
  • Console
  • Engineering at Anthropic

Platform

  • Overview
  • Marketplace
  • Claude on AWS
  • Google Cloud
  • Microsoft Foundry
  • Managed Agents

Resources

  • Overview
  • Articles
  • Webinars
  • Changelog
  • Claude partner network
  • Claude Academy
  • Customer stories
  • Events
  • Powered by Claude
  • Service partners

Help and security

  • Availability
  • Check files
  • Regional compliance
  • Report abuse
  • Security and compliance
  • Status
  • Support center

Company

  • Anthropic
  • Careers
  • Policy
  • Research
  • Anthropic news
  • Policy on the AI Exponential
  • Responsible Scaling Policy
  • Transparency

Terms and policies

  • Privacy policy
  • Responsible disclosure policy
  • Terms of service: Commercial
  • Terms of service: Consumer
  • Terms of Service: US K-12
  • Data Processing Agreement: US K-12
  • Usage Policy

Products

  • Claude
  • Claude Code
  • Claude Cowork
  • Claude Duet
  • Claude Tag
  • Claude Science
  • Claude Security
  • Claude Ship
  • Code Review
  • Download app
  • Pricing
  • Log in

Capabilities

  • Artifacts
  • Connectors
  • Plugins
  • Skills

Extensions

  • Claude in Chrome
  • Claude for Google Workspace
  • Claude for Microsoft 365

Models

  • Mythos (including Fable)
  • Opus
  • Sonnet
  • Haiku

Enterprise

  • Overview
  • Claude Code for Enterprise

Departments

  • Customer support
  • Cybersecurity
  • Legal
  • Sales

Industries

  • Financial advisors
  • Financial services
  • Government
  • Healthcare
  • Higher education
  • K-12 teachers
  • Life sciences
  • Manufacturing
  • Nonprofits
  • Small business

Programs

  • Campus
  • Frontier Academy
  • Scientists
  • Startups

Developers

  • Developer docs
  • Developer blog
  • Community
  • Console
  • Engineering at Anthropic

Platform

  • Overview
  • Marketplace
  • Claude on AWS
  • Google Cloud
  • Microsoft Foundry
  • Managed Agents

Resources

  • Overview
  • Articles
  • Webinars
  • Changelog
  • Claude partner network
  • Claude Academy
  • Customer stories
  • Events
  • Powered by Claude
  • Service partners

Help and security

  • Availability
  • Check files
  • Regional compliance
  • Report abuse
  • Security and compliance
  • Status
  • Support center

Company

  • Anthropic
  • Careers
  • Policy
  • Research
  • Anthropic news
  • Policy on the AI Exponential
  • Responsible Scaling Policy
  • Transparency

Terms and policies

  • Privacy policy
  • Responsible disclosure policy
  • Terms of service: Commercial
  • Terms of service: Consumer
  • Terms of Service: US K-12
  • Data Processing Agreement: US K-12
  • Usage Policy

© 2026 Anthropic PBC


Add to Preferred Sources