Skip to main content
Products
  • Claude
  • Claude Code
  • Claude Cowork
  • Claude Duet
  • Claude Platform
  • Claude Tag
Specialized
  • Claude Security
  • Claude Science
Capabilities
  • Artifacts
  • Connectors
  • Plugins
  • Skills
Extensions
  • Claude in Chrome
  • Claude for Google Workspace
  • Claude for Microsoft 365
Models
  • Mythos (including Fable)
  • Opus
  • Sonnet
  • Haiku
Import to Claude
Download apps
Login (opens in new tab)
Build with
  • Claude Code
  • Claude Platform
  • Claude Ship
  • Code Review
  • Managed Agents
For developers
  • Changelog
  • Claude Academy
  • Community
  • Cookbooks
  • Developer blog
  • Platform Docs
Developer docs
Console
Enterprise
  • Overview
  • Claude Code for Enterprise
  • Claude Platform
  • Claude Ship
Use Cases
  • AI Agents
  • Coding
  • Commerce
Departments
  • Customer support
  • Cybersecurity
  • Legal
  • Sales
Industries
  • Financial advisors
  • Financial services
  • Government
  • Healthcare
  • Higher education
  • K-12 teachers
  • Life sciences
  • Manufacturing
  • Nonprofits
More for enterprises
  • Claude Partner Network
  • Startup program
Browse marketplace
Customers
Contact sales
Insights
  • Resources
  • Articles
  • Webinars
  • Changelog
  • Customer stories
  • Marketplace
  • Anthropic news
Learn
  • Claude Academy
  • Courses
  • Tutorials
  • Use cases
Connect
  • Events
  • Community
  • Overview
  • API
Login
Contact salesTry Claude

Claude Resources

HomeArticlesGuidesWebinarsVideos
HomeArticlesGuidesWebinarsVideos
  • All resources
  • Agents
  • Coding
  • Cost and ROI
  • Cybersecurity
  • Data and analytics
  • Education
  • Financial services
  • Government
  • Healthcare & life sciences
  • Knowledge work
  • Law
  • Nonprofit
  • Retail & consumer goods
  • Sales and GTM
  • Security and compliance
  • Startups
  • Articles
  • Guides
  • Webinars
  • Videos

The developer newsletter

Product updates, how-tos, community spotlights, and more. Delivered monthly to your inbox.

By submitting, you acknowledge the Anthropic Privacy Policy(opens in new tab) and can unsubscribe at any time.

Small business

Running and growing a small business with Claude.

Article
Sep 15, 2026

Claude for Small Business launches new workflows, integrations, and training programs

We’re releasing new Claude for Small Business workflows and integrations to help owners run and grow their business. We're also kicking off the next leg of our Claude SMB tour, with free partner webinars and community-run workshops.

Claude for Small Business

Featured resource 1 of 3: Claude for Small Business launches new workflows, integrations, and training programs

Showing 3 of 3 resources

Article
Dec 8, 2026

Bringing QuickBooks Financial Platform into Claude

Intuit’s QuickBooks and Accountant Suite plugins let businesses and accountants manage their books in Claude and review changes before they're saved.

Claude
Article
Sep 15, 2026

Claude for Small Business launches new workflows, integrations, and training programs

We’re releasing new Claude for Small Business workflows and integrations to help owners run and grow their business. We're also kicking off the next leg of our Claude SMB tour, with free partner webinars and community-run workshops.

Claude for Small Business
Article
Sep 10, 2026

What 1,000 small business owners taught us about AI

Lina Ochman, Head of U.S. SMB at Anthropic, shares what she learned during our Claude SMB Tour, and what’s next for the program.

Claude for Small Business

© 2026 Anthropic PBC

Products

  • Claude
  • Claude Code
  • Claude Cowork
  • Claude Duet
  • Claude Tag
  • Claude Science
  • Claude Security
  • Claude Ship
  • Code Review
  • Download app
  • Pricing
  • Log in

Capabilities

  • Artifacts
  • Connectors
  • Plugins
  • Skills

Extensions

  • Claude in Chrome
  • Claude for Google Workspace
  • Claude for Microsoft 365

Models

  • Mythos (including Fable)
  • Opus
  • Sonnet
  • Haiku

Enterprise

  • Overview
  • Claude Code for Enterprise

Departments

  • Customer support
  • Cybersecurity
  • Legal
  • Sales

Industries

  • Financial advisors
  • Financial services
  • Government
  • Healthcare
  • Higher education
  • K-12 teachers
  • Life sciences
  • Manufacturing
  • Nonprofits
  • Small business

Programs

  • Campus
  • Frontier Academy
  • Scientists
  • Startups

Developers

  • Developer docs
  • Developer blog
  • Community
  • Console
  • Engineering at Anthropic

Platform

  • Overview
  • Marketplace
  • Claude on AWS
  • Google Cloud
  • Microsoft Foundry
  • Managed Agents

Resources

  • Overview
  • Articles
  • Webinars
  • Changelog
  • Claude partner network
  • Claude Academy
  • Customer stories
  • Events
  • Powered by Claude
  • Service partners

Help and security

  • Availability
  • Check files
  • Regional compliance
  • Report abuse
  • Security and compliance
  • Status
  • Support center

Company

  • Anthropic
  • Careers
  • Policy
  • Research
  • Anthropic news
  • Policy on the AI Exponential
  • Responsible Scaling Policy
  • Transparency

Terms and policies

  • Privacy policy
  • Responsible disclosure policy
  • Terms of service: Commercial
  • Terms of service: Consumer
  • Terms of Service: US K-12
  • Data Processing Agreement: US K-12
  • Usage Policy

Products

  • Claude
  • Claude Code
  • Claude Cowork
  • Claude Duet
  • Claude Tag
  • Claude Science
  • Claude Security
  • Claude Ship
  • Code Review
  • Download app
  • Pricing
  • Log in

Capabilities

  • Artifacts
  • Connectors
  • Plugins
  • Skills

Extensions

  • Claude in Chrome
  • Claude for Google Workspace
  • Claude for Microsoft 365

Models

  • Mythos (including Fable)
  • Opus
  • Sonnet
  • Haiku

Enterprise

  • Overview
  • Claude Code for Enterprise

Departments

  • Customer support
  • Cybersecurity
  • Legal
  • Sales

Industries

  • Financial advisors
  • Financial services
  • Government
  • Healthcare
  • Higher education
  • K-12 teachers
  • Life sciences
  • Manufacturing
  • Nonprofits
  • Small business

Programs

  • Campus
  • Frontier Academy
  • Scientists
  • Startups

Developers

  • Developer docs
  • Developer blog
  • Community
  • Console
  • Engineering at Anthropic

Platform

  • Overview
  • Marketplace
  • Claude on AWS
  • Google Cloud
  • Microsoft Foundry
  • Managed Agents

Resources

  • Overview
  • Articles
  • Webinars
  • Changelog
  • Claude partner network
  • Claude Academy
  • Customer stories
  • Events
  • Powered by Claude
  • Service partners

Help and security

  • Availability
  • Check files
  • Regional compliance
  • Report abuse
  • Security and compliance
  • Status
  • Support center

Company

  • Anthropic
  • Careers
  • Policy
  • Research
  • Anthropic news
  • Policy on the AI Exponential
  • Responsible Scaling Policy
  • Transparency

Terms and policies

  • Privacy policy
  • Responsible disclosure policy
  • Terms of service: Commercial
  • Terms of service: Consumer
  • Terms of Service: US K-12
  • Data Processing Agreement: US K-12
  • Usage Policy

© 2026 Anthropic PBC


Add to Preferred Sources