Startups

Building and growing a startup with Claude.

Showing 11 of 11 resources

Article
Nov 13, 2026

The Claude Tag guide for startups

How leading startups use Claude Tag to ship faster and scale operations

Claude Tag
Article
Nov 10, 2026

How Curative is building a national provider network with agents on Claude

Curative’s deal-making agent negotiates 2,000+ provider contracts a week.

Claude Platform 1 more: Claude Code
Article
Oct 6, 2026

We’re expanding the Claude Startups program to help founders build

Article
Oct 5, 2026

How Cresta turned CX expertise into an agent builder on the Claude Agent SDK

See how Cresta built Conductor, an agent that builds other agents, on the Claude Agent SDK, and how the team evaluates it with every new Claude model.

Claude Platform
Article
Aug 20, 2026

The Claude Code guide for startups

How fast-growing startups use Claude Code to ship—five operating principles drawn from interviews with more than a dozen companies.

Claude Code
Webinar
On demand

Startup Builds: Getting Started with Loops

Join Mark Nowicki from Anthropic’s Applied AI team for a live session on the four loop patterns in Claude Code, and which one to…

Claude Code
(opens in new tab)
Article
Jul 22, 2026

How Outtake built a cyber investigator on Claude

How Outtake ensures multi-hour agent sessions stay on track to uncover attack network operations

Claude Code 1 more: Claude Platform
Article
May 14, 2026

The founder's playbook: Building an AI-native startup

We share how founders are using AI at every stage of the startup journey, with practical exercises, frameworks, and prompts for using Claude.

Claude Cowork 3 more: Claude Platform, Claude Code, and Claude apps
Webinar
On demand

From 0 to 1: How Zingage Built AI-Powered Home Care on Claude

Victor Hunt, Co-founder and CEO, built Zingage from a personal mission into an AI-powered platform serving 400+ home care…

Claude Platform
(opens in new tab)
Article
Nov 17, 2025

How three YC startups built their companies with Claude Code

From non-technical founders winning government contracts to solo devs building at scale, here’s how agentic coding is re-writing the startup playbook.

Claude Code
Article
Nov 3, 2025

Building AI agents for startups

For resource-constrained startups, AI agents autonomously handle complex processes, reclaiming founder time, providing expert-level capabilities, and maintaining quality while moving fast.

Claude Platform