Videos
Watchable demos, talks, and tutorials from the teams building and using Claude.
Featured resource 1 of 5: Claude Code Review, explained
Showing 5 of 64 resources
Video
Claude Fable 5: working at the frontier
We asked 5 teams what’s now possible with Claude Fable 5.
(opens in new tab)
Video
How Squidsoup makes art installations with Claude
Squidsoup is a collective of artists and designers who make immersive experiences with sound, light and space.
(opens in new tab)
Video
The future of work with @Claude
"In the past, you had to open Claude and ask. With Claude Tag, Claude jumps in."
Claude Tag 1 more: Claude Code
(opens in new tab)
Video
Introducing Claude Science (now in beta)
Introducing Claude Science, a new research app from Anthropic now in public beta.
Claude Science
(opens in new tab)
Video
How Spotify runs agents across 20M+ lines of code, with Niklas Gustavsson
At Spotify, employees can describe an idea and have Claude build a working prototype in an hour or two.
Claude Code 1 more: Claude Cowork
(opens in new tab)
Showing 5 of 64 resources
View previous