Webinars

Live and recorded sessions with Anthropic and customer teams — demos, deep dives, Q&A, and practical takeaways.

Showing 7 of 134 resources

Webinar
On demand

Building the future of AI coding with MCP in VS Code and Claude

Discover how VS Code's full MCP implementation unlocks powerful AI coding workflows with Claude. This technical deep dive covers…

MCP
Webinar
On demand

Scaling development with remote agents: Best practices and deep dive with Augment Code

Join Augment Code and Anthropic for an exclusive technical deep dive into how remote agents are transforming software…

Claude Platform
Webinar
On demand

How Cursor is pioneering new coding frontiers with Claude Opus 4

Hear how Cursor is transforming software development with their AI code editor powered by frontier models like Claude Opus 4.…

Claude Platform
Webinar
On demand

Transforming the world's largest sovereign wealth fund with Agentic AI: NBIM’s journey with Anthropic and AWS

Discover how Norges Bank Investment Management (NBIM), manager of the world's largest sovereign wealth fund valued at ~$1.8…

Claude Platform
Webinar
On demand

Claude Code Live: Origin story, live demos, & best practices

Join the creators of Claude Code for a behind-the-scenes look at Anthropic's first AI agent. In this technical session, you'll…

Claude Code
Webinar
On demand

AI agents in the Enterprise: Leadership lessons and demos from Box and Anthropic

Join us for a technical deep dive into AI agents with leaders from Anthropic and Box. You’ll get practical leadership lessons on…

Claude Platform
Webinar
On demand

Claude for Work: Unlocking the power of Claude with research and the Google Workspace integration

Join us for an exclusive look at Claude’s newest capabilities: Research and Google Workspace integration. In this session,…

Claude apps

Showing 7 of 134 resources

View previous

Webinar series